Claude Academy
AI Fluency
Products
Resources
Search or ask
Loading
AI Fluency
Products
Resources
Courses
Quiz 1 of 1 · AI Capabilities and Limitations
Course Quiz
Academy
/
Courses
/
AI Capabilities and Limitations
AI Capabilities and Limitations
Course Quiz
Quiz
8 min
Loading
Previous lesson
Next Steps
Up next
Completion badge
Quiz 1 of 1 · AI Capabilities and Limitations
Course Quiz
Getting started
Intro to AI Capabilities and Limitations
What We Mean by AI
How AI Gets Its Character
Next Token Prediction
Next Token Prediction
Try It Out: Next Token Prediction
Knowledge
Knowledge
Try It Out: Knowledge
Working Memory
Working Memory
Try It Out: Working Memory
Steerability
Steerability
Try It Out: Steerability
Putting it all together and next steps
When Properties Collide
Next Steps
Course Quiz
Quiz
Completion badge