Welcome to the AI Capabilities and Limitations Course
Loading
Intro to AI Capabilities and Limitations · 4 min
SummaryTranscript
The 4D Framework teaches YOU how to collaborate with AI. This course teaches you how AI is able to work with you. Together they're one system: human competencies on one side and machine properties on the other.
A mental model of the machine
Key takeaways
- The AI Fluency Framework (4Ds) describes human competencies. This course describes the machine properties those competencies respond to.
- Generative AI has four core properties: Next Token Prediction, knowledge, working memory, and steerability.
- This material is durable because the properties stay stable even as models improve. Boundaries shift but the properties remain the same.
Exercises
Mapping Your Current AI Use
Why? This is the foundation for every exercise that follows in this course.
- List 4–6 tasks you've actually used AI for in the last two weeks. If you haven't used AI much yet, list tasks you'd like to use it for. Be specific: "drafted a client email explaining a project delay" tells you something. "Writing" doesn't.
- For each task, note one line: did the output land on the first try, or did you need to rework it before it was usable? Don't overthink this. A quick gut check is fine.
- Now share your list with Claude (or any AI assistant) and ask: "For each of these tasks, what's one way this could go wrong if I'm not paying attention?" See if the failure modes it names feel relatable. If they don't, push back: "That doesn't match my experience. Here's what actually went wrong..."
Hold onto this list. You'll return to it in every lesson, and it'll look different each time you do.
Lesson reflection
- Which of your listed tasks felt "safe" to hand to AI, and which felt risky? Can you articulate why yet?
- What's one AI behavior you've noticed (good or bad) that you couldn't explain at the time?
What's next
Before the four properties, we need to draw a line around what "AI" means in this course. We're talking specifically about generative AI and how it's different from other forms of AI.