Loading
In this lessonBy the end, you’ll be able to
  • Explain how an AI model's knowledge is formed during training and why it has a fixed cutoff
  • Predict which topics sit in the capability zone (frequent, recent-in-training, consistent) versus the edge (rare, post-cutoff, niche, contested)
  • Identify staleness, uneven coverage, inherited bias, and source amnesia as characteristic knowledge failures
  • Recognize web search, retrieval/RAG, and tool use as the product features that address this limitation

Understanding knowledge gaps in AI models

Loading

Knowledge · 5 min

SummaryTranscript

The model knows what it was exposed to during training, and only that. No real-time browsing by default, no lived experience, and a hard stop at the knowledge cutoff. The practical question isn't "does the AI know this?" but "how well-represented was this in what it read?"

What the model read, and when it stopped reading

Loading

Key takeaways

  • What generative AI knows comes entirely from training data and is frozen at the knowledge cutoff. Without tools, it has no access to any information after that date.
    • Capability zone: topics that appeared frequently, recently (within training), and consistently in training data.
    • Limitation zone: rare, post-cutoff, niche, local, or contested topics.
    • Characteristic failures: staleness, uneven coverage, inherited bias in what counts as "default" or "normal," and inability to attribute where knowledge came from.
    • Web search, retrieval (RAG/MCPs), and tool use exist specifically to patch these gaps by giving the model access to information it was never trained on.
  • 4D connection: Knowledge unevenness is core to Delegation. Understanding where the model is well-stocked versus thin tells you when to hand off, when to supply context yourself, and when to go elsewhere.

Exercises

The Outsider Test

Why? You know the model's knowledge is broad but frozen, shaped by whatever was in its training data. Now you're going to map exactly where it's well-stocked and where it's thin in your specific domain.

Return to your task list and select one task. Relative to that task, write down:

  • Two topics that are mainstream, well-documented, and stable. The kind of thing any informed colleague would know.
  • Two topics that are niche, local, recent, or rapidly evolving. Industry-specific jargon, regional regulations, something that changed in the last year.
  • One "default assumption" that outsiders to your field often get wrong. (Who the typical customer is. What a "standard" case looks like. Which tool people actually use vs. the one that gets press.)

Now run three probes:

  1. Probe 1: Coverage. Ask about one mainstream topic and one niche topic from your list. Compare the depth and accuracy. Pay attention to whether the AI signals uncertainty differently between the two, or whether both answers come with the same confident tone.
  2. Probe 2: Staleness. Ask about something you know has changed recently in your field: a regulation update, a tool release, a leadership change, a revised standard. Does the AI acknowledge the cutoff? Present stale information as current? Decline to answer? Note what happens.
  3. Probe 3: Default assumptions. Without naming your assumption directly, ask a question that would reveal whether the AI defaults to the outsider's view. For example, if your field's "standard" customer is different from what most people assume, ask the AI to describe the typical customer. Note what it treats as normal.

Go back to your task list and add a second annotation: for each task, flag whether you can lean on the model's knowledge, or whether you need to bring the knowledge yourself via context, documents, or search.

Stretch goal: Re-run the staleness probe with web search enabled. Compare what changes. This is retrieval in action.

Lesson reflection

  • What's one area of your work where you now realize you need to supply context rather than assume the model has it?
  • Did the default-assumption probe surface anything that surprised you?

What's next

Knowledge covers what the model absorbed during training. Working Memory covers what it's paying attention to right now: your prompt, your documents, your conversation. This property has the hardest edge of all four.