Claude Academy
AI Fluency
Products
Resources
Search or ask
Loading
AI Fluency
Products
Resources
Courses
Lesson 5 of 13 · AI Capabilities and Limitations
Try It Out: Next Token Prediction
Academy
/
Courses
/
AI Capabilities and Limitations
AI Capabilities and Limitations
Try It Out: Next Token Prediction
Lesson 5
5 min
Loading
Previous lesson
Next Token Prediction
Next lesson
Knowledge
Lesson 5 of 13 · AI Capabilities and Limitations
Try It Out: Next Token Prediction
Getting started
Intro to AI Capabilities and Limitations
What We Mean by AI
How AI Gets Its Character
Next Token Prediction
Next Token Prediction
Try It Out: Next Token Prediction
Knowledge
Knowledge
Try It Out: Knowledge
Working Memory
Working Memory
Try It Out: Working Memory
Steerability
Steerability
Try It Out: Steerability
Putting it all together and next steps
When Properties Collide
Next Steps
Course Quiz
Quiz
Completion badge