Claude Academy
AI Fluency
Products
Resources
Search or ask
Loading
AI Fluency
Products
Resources
Courses
Lesson 7 of 13 · AI Capabilities and Limitations
Try It Out: Knowledge
Academy
/
Courses
/
AI Capabilities and Limitations
AI Capabilities and Limitations
Try It Out: Knowledge
Lesson 7
5 min
Loading
Previous lesson
Knowledge
Next lesson
Working Memory
Lesson 7 of 13 · AI Capabilities and Limitations
Try It Out: Knowledge
Getting started
Intro to AI Capabilities and Limitations
What We Mean by AI
How AI Gets Its Character
Next Token Prediction
Next Token Prediction
Try It Out: Next Token Prediction
Knowledge
Knowledge
Try It Out: Knowledge
Working Memory
Working Memory
Try It Out: Working Memory
Steerability
Steerability
Try It Out: Steerability
Putting it all together and next steps
When Properties Collide
Next Steps
Course Quiz
Quiz
Completion badge