Loading

Context Degradation

When more context makes things worse

A natural instinct when using AI is to give it everything. Paste in the whole document. Include every message. Add all the context you can find. More information means better answers, right?

Not always. There's a phenomenon that anyone who has crammed for an exam knows intuitively: there's a limit to how much you can hold in mind at once. And the things in the middle tend to disappear first.

Before we talk about how this affects AI models, let's see how it affects you.

The Memory Test

Loading

The U-Shaped Curve

What you just experienced has a name: the serial position effect. Psychologists have studied it for over a century. Items at the beginning of a list benefit from primacy (they get rehearsed more), and items at the end benefit from recency (they're still fresh). The middle gets neither advantage.

Loading

The fascinating part: large language models exhibit the same pattern. In 2023, researchers at Stanford tested what happens when you place a key fact at different positions within a long context window. Accuracy was highest when the fact appeared at the very beginning or very end — and dropped by more than 30% when it was buried in the middle.

This isn't a quirk. It's structural. Transformer attention patterns naturally weight the edges of the context window more heavily.

What This Means for Prompting

If you paste a 20-page document into a prompt and ask a question about something on page 11, the model is more likely to miss it than something on page 1 or page 20. This has real implications for how you structure context.

Loading

The practical advice is straightforward: put your most important instructions at the beginning and end of the context. If a constraint absolutely must be followed, state it early in the system prompt and restate it near the end. Don't rely on the model to give equal weight to everything in between.

This is the starting point, not the ceiling. As you get more fluent you'll discover increasingly sophisticated ways to structure context so the model reliably understands what matters — leveraging where in the window information sits, what to include versus cut, and how to keep critical instructions from sliding into the dead zone. The goal is always the same: make it obvious to Claude what you actually need.

The Bigger Picture

Context degradation is the reason that "just give it more context" is not always the answer. Every piece of context you add pushes other pieces further into the middle — the attention dead zone. This is the core tension of context engineering: not just what to include, but where to put it and what to leave out.

Your own memory test told you this already. The words in the middle vanished. The same thing happens inside every long conversation, every pasted document, every context window that's been filled to the brim. The fix isn't more — it's smarter.