Claude Academy
AI Fluency
Products
Resources
Search or ask
Loading
AI Fluency
Products
Resources
Courses
Lesson 11 of 13 · AI Capabilities and Limitations
Try It Out: Steerability
Academy
/
Courses
/
AI Capabilities and Limitations
AI Capabilities and Limitations
Try It Out: Steerability
Lesson 11
5 min
Loading
Previous lesson
Steerability
Next lesson
When Properties Collide
Lesson 11 of 13 · AI Capabilities and Limitations
Try It Out: Steerability
Getting started
Intro to AI Capabilities and Limitations
What We Mean by AI
How AI Gets Its Character
Next Token Prediction
Next Token Prediction
Try It Out: Next Token Prediction
Knowledge
Knowledge
Try It Out: Knowledge
Working Memory
Working Memory
Try It Out: Working Memory
Steerability
Steerability
Try It Out: Steerability
Putting it all together and next steps
When Properties Collide
Next Steps
Course Quiz
Quiz
Completion badge